# Financial Services Plugins

Cowork plugins and Claude Managed Agent templates for financial services. Each named agent ships two ways from one source.

## Repository Structure

```
├── plugins/
│   ├── agent-plugins/               #   named agents — one self-contained plugin each
│   │   └── <slug>/
│   │       ├── .claude-plugin/plugin.json
│   │       ├── agents/<slug>.md     #   ← canonical system prompt (one source, two wrappers)
│   │       └── skills/              #   ← bundled copies, synced from vertical-plugins/
│   ├── vertical-plugins/            #   FSI verticals — skill sources, commands, MCPs
│   │   └── <vertical>/
│   │       ├── .claude-plugin/plugin.json
│   │       ├── commands/
│   │       ├── skills/
│   │       └── .mcp.json
│   └── partner-built/               #   partner plugins (LSEG, S&P Global)
├── managed-agent-cookbooks/         # CMA cookbooks (one dir per named agent)
│   └── <slug>/
│       ├── agent.yaml               #   system + skills → ../../plugins/agent-plugins/<slug>/...
│       ├── subagents/*.yaml         #   depth-1 leaf workers
│       ├── steering-examples.json
│       └── README.md                #   security tier + handoff notes
├── claude-for-msft-365-install/     # admin tooling for the Microsoft 365 add-in (separate from FSI plugins)
└── scripts/                         # deploy-managed-agent.sh, check.py, validate.py, orchestrate.py, sync-agent-skills.py
```

Run `python3 scripts/check.py` before committing — it lints every manifest, verifies all `system.file` / `skills.path` / `callable_agents.manifest` references resolve, fails if any `agent-plugins/<slug>/skills/` copy has drifted from its `vertical-plugins/` source, and rejects non-ASCII bytes in a `.ps1` without a UTF-8 BOM.

**Keep `.ps1` files pure ASCII.** Windows PowerShell 5.1 — still the default shell on managed Windows — decodes a BOM-less `.ps1` using the machine's ANSI code page, not UTF-8. An em dash or curly quote becomes mojibake that can contain a literal `"`, which terminates a string and makes the whole script fail to *parse*. Write `--`, not `—`. This is invisible on macOS and fatal on Windows; `check.py` gates it. **Edit skills in `vertical-plugins/`**, then run `python3 scripts/sync-agent-skills.py` to propagate into the agent bundles.

`check.py` also self-installs a `pre-commit` hook (`git config core.hooksPath .githooks` — no Husky/Node). The hook patch-bumps any plugin's `.claude-plugin/plugin.json` `version` so a branch ends up exactly one patch ahead of `main` (bumped once, not per commit — a plugin's `version` gates update delivery to already-installed users). The `version-bump` GitHub Action enforces the same rule on PRs as a backstop. Bypass a single commit with `git commit --no-verify`; bump logic lives in `scripts/version_bump.py`.

## Key Files

- `marketplace.json`: Marketplace manifest - registers all plugins with source paths
- `plugin.json`: Plugin metadata - name, description, version, and component discovery settings
- `commands/*.md`: Slash commands invoked as `/plugin:command-name`
- `skills/*/SKILL.md`: Detailed knowledge and workflows for specific tasks
- `*.local.md`: User-specific configuration (gitignored)
- `mcp-categories.json`: Canonical MCP category definitions shared across plugins

## Development Workflow

1. Edit markdown files directly - changes take effect immediately
2. Test commands with `/plugin:command-name` syntax
3. Skills are invoked automatically when their trigger conditions match
