# Claude for Financial Services

Reference agents, skills, and data connectors for the financial-services workflows we see most — investment banking, equity research, private equity, and wealth management.

Everything here is available **two ways from one source**: install it as a [Claude Cowork](https://claude.com/product/cowork) plugin, or deploy it through the [Claude Managed Agents API](https://docs.claude.com/en/api/managed-agents) behind your own workflow engine. Same system prompt, same skills — you choose where it runs.

> [!IMPORTANT]
> Nothing in this repository constitutes investment, legal, tax, or accounting advice. These agents draft analyst work product — models, memos, research notes, reconciliations — for review by a qualified professional. They do not make investment recommendations, execute transactions, bind risk, post to a ledger, or approve onboarding; every output is staged for human sign-off. You are responsible for verifying outputs and for compliance with the laws and regulations that apply to your firm.

What's in the repo:

- **[Agents](#agents)** — named, end-to-end workflow agents (Pitch Agent, Market Researcher, GL Reconciler, …). Each ships as a Cowork plugin **and** as a [Claude Managed Agent template](./managed-agent-cookbooks) you deploy via `/v1/agents`.
- **[Vertical plugins](#vertical-plugins)** — the underlying skills, slash commands, and data connectors, bundled by FSI vertical. Install these on their own if you just want `/comps`, `/dcf`, `/earnings` and the connectors without a full agent.

## Agents

Each agent is named for the workflow it runs. They're starting points: install the ones that match your work, then tune the prompts, skills, and connectors to how your firm does it.

Each agent plugin is **self-contained** — it bundles the skills it uses, so installing the agent is all you need.

| Function | Agent | What it does |
|---|---|---|
| **Coverage & advisory** | **[Pitch Agent](./plugins/agent-plugins/pitch-agent)** | Comps, precedents, LBO → branded pitch deck, end to end |
| | **[Meeting Prep Agent](./plugins/agent-plugins/meeting-prep-agent)** | Briefing pack before every client meeting |
| **Research & modeling** | **[Market Researcher](./plugins/agent-plugins/market-researcher)** | Sector or theme → industry overview, competitive landscape, peer comps, ideas shortlist |
| | **[Earnings Reviewer](./plugins/agent-plugins/earnings-reviewer)** | Earnings call + filings → model update → note draft |
| | **[Model Builder](./plugins/agent-plugins/model-builder)** | DCF, LBO, 3-statement, comps — live in Excel |
| **Fund admin & finance ops** | **[Valuation Reviewer](./plugins/agent-plugins/valuation-reviewer)** | Ingests GP packages, runs valuation template, stages LP reporting |
| | **[GL Reconciler](./plugins/agent-plugins/gl-reconciler)** | Finds breaks, traces root cause, routes for sign-off |
| | **[Month-End Closer](./plugins/agent-plugins/month-end-closer)** | Accruals, roll-forwards, variance commentary |
| | **[Statement Auditor](./plugins/agent-plugins/statement-auditor)** | Audits LP statements before distribution |
| **Operations & onboarding** | **[KYC Screener](./plugins/agent-plugins/kyc-screener)** | Parses onboarding docs, runs the rules engine, flags gaps |

For Managed Agent deployment — `agent.yaml`, leaf-worker subagents, steering-event examples, and per-agent security notes — see **[managed-agent-cookbooks/](./managed-agent-cookbooks)**.

## Repository Layout

```
plugins/
  agent-plugins/               # Named agents — one self-contained plugin each
  vertical-plugins/            # Skill + command bundles by FSI vertical, plus MCP connectors
  partner-built/               # Partner-authored plugins (LSEG, S&P Global)
managed-agent-cookbooks/       # Claude Managed Agent cookbooks — one dir per agent
claude-for-msft-365-install/   # Admin tooling to provision the Claude Microsoft 365 add-in
scripts/                       # deploy-managed-agent.sh · check.py · validate.py · orchestrate.py · sync-agent-skills.py
```

## Getting Started

### Cowork

In Cowork, open **Settings → Plugins → Add plugin** and either:

- **Paste this repo URL** — `https://github.com/anthropics/financial-services` — then pick the agents and verticals you want from the marketplace list, or
- **Upload a zip** — zip any directory under `plugins/` (e.g. `plugins/agent-plugins/pitch-agent/`) and drop it in.

### Claude Code

```bash
# Add the marketplace
claude plugin marketplace add anthropics/financial-services

# Core skills + connectors (install first)
claude plugin install financial-analysis@claude-for-financial-services

# Named agents — pick the ones you want
claude plugin install pitch-agent@claude-for-financial-services
claude plugin install gl-reconciler@claude-for-financial-services
claude plugin install market-researcher@claude-for-financial-services

# Vertical skill bundles
claude plugin install investment-banking@claude-for-financial-services
claude plugin install equity-research@claude-for-financial-services
```

Once installed, agents appear in Cowork dispatch, skills fire automatically when relevant, and slash commands are available in your session (`/comps`, `/dcf`, `/earnings`, `/ic-memo`, …).

### Claude Managed Agents

```bash
export ANTHROPIC_API_KEY=sk-ant-...
scripts/deploy-managed-agent.sh gl-reconciler
```

Each template under [`managed-agent-cookbooks/`](./managed-agent-cookbooks) references the same system prompt and skills as its plugin counterpart. The deploy script resolves file references, uploads skills, creates leaf-worker subagents, and POSTs the orchestrator to `/v1/agents`. See [`scripts/orchestrate.py`](./scripts/orchestrate.py) for a reference event loop that routes `handoff_request` events between agents via your own orchestration layer.

> **Research Preview:** subagent delegation (`callable_agents`) is a preview capability. See per-agent READMEs for security and handoff guidance.

## How It Fits Together

| | What it is | Where it lives |
|---|---|---|
| **Agents** | Self-contained plugins that own a workflow end to end — system prompt plus the skills it uses. Cowork and the Managed Agent wrapper both reference the same directory. | `plugins/agent-plugins/<slug>/` |
| **Skills** | Domain expertise, conventions, and step-by-step methods Claude draws on automatically when relevant. Authored once in the verticals; each agent bundles a synced copy of the ones it needs. | `plugins/vertical-plugins/<vertical>/skills/` (source) · `plugins/agent-plugins/<slug>/skills/` (bundled) |
| **Commands** | Slash actions you trigger explicitly (`/comps`, `/earnings`, `/ic-memo`). | `plugins/vertical-plugins/<vertical>/commands/` |
| **Connectors** | [MCP servers](https://modelcontextprotocol.io/) that wire Claude to your data — terminals, research platforms, document stores. | `plugins/vertical-plugins/financial-analysis/.mcp.json` |
| **Managed-agent wrappers** | `agent.yaml` + depth-1 subagents + steering examples for headless deployment. | `managed-agent-cookbooks/<slug>/` |

Everything is file-based — markdown and JSON, no build step.

## Vertical Plugins

Start with **financial-analysis** — it carries the shared modeling skills and all data connectors. Add verticals for the workflows you need.

| Plugin | What it adds |
|---|---|
| **[financial-analysis](./plugins/vertical-plugins/financial-analysis)** *(core)* | Comps, DCF, LBO, 3-statement, deck QC, Excel audit. All 11 data connectors. |
| **[investment-banking](./plugins/vertical-plugins/investment-banking)** | CIMs, teasers, process letters, buyer lists, merger models, deal tracking. |
| **[equity-research](./plugins/vertical-plugins/equity-research)** | Earnings notes, initiations, model updates, thesis and catalyst tracking. |
| **[private-equity](./plugins/vertical-plugins/private-equity)** | Sourcing, screening, diligence checklists, IC memos, portfolio monitoring. |
| **[fund-admin](./plugins/vertical-plugins/fund-admin)** | GL recon, break tracing, accruals, roll-forwards, variance commentary, NAV tie-out. |
| **[operations](./plugins/vertical-plugins/operations)** | KYC document parsing and rules-grid evaluation. |
| **[claude-for-financial-advisors](./claude-for-financial-advisors)** | Advisor workflows: meeting prep and follow-up, compliance pre-check, prospect intake, rebalance review, alts and estate briefs, on live data from the advisor's CRM, portfolio, planning, and estate platforms. |
| **[lseg](./plugins/partner-built/lseg)** *(partner)* | Bond RV, swap curves, FX carry, options vol, macro-rates monitoring on LSEG data. |
| **[sp-global](./plugins/partner-built/spglobal)** *(partner)* | Tear sheets, earnings previews, funding digests on S&P Capital IQ. |

## MCP Integrations

All connectors are centralized in the **financial-analysis** core plugin and shared across the rest.

| Provider | URL |
|---|---|
| [Daloopa](https://www.daloopa.com/) | `https://mcp.daloopa.com/server/mcp` |
| [Morningstar](https://www.morningstar.com/) | `https://mcp.morningstar.com/mcp` |
| [S&P Global](https://www.spglobal.com/) | `https://kfinance.kensho.com/integrations/mcp` |
| [FactSet](https://www.factset.com/) | `https://mcp.factset.com/mcp` |
| [Moody's](https://www.moodys.com/) | `https://api.moodys.com/genai-ready-data/m1/mcp` |
| [MT Newswires](https://www.mtnewswires.com/) | `https://vast-mcp.blueskyapi.com/mtnewswires` |
| [Aiera](https://www.aiera.com/) | `https://mcp-pub.aiera.com` |
| [LSEG](https://www.lseg.com/) | `https://api.analytics.lseg.com/lfa/mcp` |
| [PitchBook](https://pitchbook.com/) | `https://premium.mcp.pitchbook.com/mcp` |
| [Chronograph](https://www.chronograph.pe/) | `https://ai.chronograph.pe/mcp` |
| [Egnyte](https://www.egnyte.com/) | `https://mcp-server.egnyte.com/mcp` |
| [Box](https://www.box.com/home) | `https://mcp.box.com` |

> MCP access may require a subscription or API key from the provider.

## Claude for Microsoft 365 — Install Tooling

If your firm runs Claude inside Excel, PowerPoint, Word, and Outlook via the Microsoft 365 add-in, [`claude-for-msft-365-install/`](./claude-for-msft-365-install) is the admin tooling to provision it against **your own cloud** — Vertex AI, Bedrock, or an internal LLM gateway — instead of Anthropic's API.

It's a Claude Code plugin (not a Cowork plugin) that walks an IT admin through generating the customized add-in manifest, granting Azure admin consent, and writing per-user routing config via Microsoft Graph. Install with:

```bash
claude plugin install claude-for-msft-365-install@claude-for-financial-services
/claude-for-msft-365-install:setup
```

This is separate from the agents and vertical plugins above — it's the on-ramp that gets the add-in deployed in a tenant, after which the agents and skills here are what runs inside it.

## Making It Yours

These are reference templates — they get better when you tune them to how your firm works.

- **Swap connectors** — point `.mcp.json` at your data providers and internal systems.
- **Add firm context** — drop your terminology, processes, and formatting standards into skill files.
- **Bring your templates** — `/ppt-template` teaches Claude your branded PowerPoint layouts.
- **Adjust agent scope** — edit `agents/<slug>.md` to match how your team actually runs the workflow.
- **Add your own** — copy the structure for workflows we haven't covered.

## Skill & Command Reference

<details>
<summary><b>financial-analysis</b> — core modeling, Excel, deck QC</summary>

| Skill | Command | Description |
|---|---|---|
| comps-analysis | `/comps` | Comparable company analysis with trading multiples |
| dcf-model | `/dcf` | DCF valuation with WACC and sensitivity analysis |
| lbo-model | `/lbo` | Leveraged buyout model |
| 3-statement-model | `/3-statement-model` | Populate 3-statement financial model templates |
| audit-xls | `/debug-model` | Excel model audit — formula tracing, hardcode detection, balance checks |
| clean-data-xls | — | Normalize and clean tabular data in Excel |
| deck-refresh | — | Re-link and refresh embedded charts/tables across a deck |
| competitive-analysis | `/competitive-analysis` | Competitive landscape and market positioning |
| ib-check-deck | — | QC presentations for errors and consistency |
| pptx-author | — | Produce a `.pptx` file headlessly (Managed Agent mode) |
| xlsx-author | — | Produce a `.xlsx` file headlessly (Managed Agent mode) |
| ppt-template-creator | `/ppt-template` | Create reusable PPT template skills |
| skill-creator | — | Guide for creating new skills |

</details>

<details>
<summary><b>investment-banking</b> — deal materials and execution</summary>

| Skill | Command | Description |
|---|---|---|
| strip-profile | `/one-pager` | One-page company profiles for pitch books |
| pitch-deck | — | Populate pitch deck templates with data |
| datapack-builder | — | Build data packs from CIMs and filings |
| cim-builder | `/cim` | Draft Confidential Information Memorandums |
| teaser | `/teaser` | Anonymous one-page company teasers |
| buyer-list | `/buyer-list` | Strategic and financial buyer universe |
| merger-model | `/merger-model` | Accretion/dilution M&A analysis |
| process-letter | `/process-letter` | Bid instructions and process correspondence |
| deal-tracker | `/deal-tracker` | Track live deals, milestones, and action items |

</details>

<details>
<summary><b>equity-research</b> — coverage and publishing</summary>

| Skill | Command | Description |
|---|---|---|
| earnings-analysis | `/earnings` | Post-earnings quarterly update reports |
| earnings-preview | `/earnings-preview` | Pre-earnings scenario analysis and key metrics |
| initiating-coverage | `/initiate` | Institutional-quality initiation reports |
| model-update | `/model-update` | Update financial models with new data |
| morning-note | `/morning-note` | Morning meeting notes and trade ideas |
| sector-overview | `/sector` | Industry landscape and thematic reports |
| thesis-tracker | `/thesis` | Maintain and update investment theses |
| catalyst-calendar | `/catalysts` | Track upcoming catalysts across coverage |
| idea-generation | `/screen` | Stock screening and idea sourcing |

</details>

<details>
<summary><b>private-equity</b> — sourcing through portfolio ops</summary>

| Skill | Command | Description |
|---|---|---|
| deal-sourcing | `/source` | Discover companies, check CRM, draft founder outreach |
| deal-screening | `/screen-deal` | Quick pass/fail on inbound CIMs and teasers |
| dd-checklist | `/dd-checklist` | Diligence checklists by workstream |
| dd-meeting-prep | `/dd-prep` | Prep for management presentations and expert calls |
| unit-economics | `/unit-economics` | ARR cohorts, LTV/CAC, net retention, revenue quality |
| returns-analysis | `/returns` | IRR/MOIC sensitivity tables |
| ic-memo | `/ic-memo` | Investment committee memo drafting |
| portfolio-monitoring | `/portfolio` | Track portfolio company KPIs and variances |
| value-creation-plan | `/value-creation` | Post-close 100-day plans and EBITDA bridges |
| ai-readiness | `/ai-readiness` | Assess a portfolio company's AI readiness |

</details>

## Contributing

Everything here is markdown and YAML. Fork, edit, PR. For new content:

- New skill → add it under `plugins/vertical-plugins/<vertical>/skills/`, then run `python3 scripts/sync-agent-skills.py` to propagate to any agent that bundles it.
- New agent → `plugins/agent-plugins/<slug>/` (with `agents/<slug>.md` + `skills/`) and a matching `managed-agent-cookbooks/<slug>/`.
- Run `python3 scripts/check.py` before pushing — it lints every manifest, verifies all cross-file references resolve, and fails if any bundled skill has drifted from its vertical source.

## License

[Apache License 2.0](./LICENSE)
